# Publish to the directory
Source: https://claude.com/docs/directory/publish

Submit a plugin or MCP connector to Anthropic's directory: the two submission kinds, who can submit, what review involves, and where to start.

The [directory](https://claude.ai/directory) is Anthropic's catalog of plugins and connectors that people browse inside Claude.

This page is for developers who have built a plugin, or the MCP server behind one, and want it listed. Anyone on a paid Claude plan can submit, there's no partner program to apply to first, and Anthropic checks each submission before it's listed.

If you're ready to submit, open the [developer portal](https://claude.ai/directory/manage) or jump to [Start a submission in the developer portal](#start-a-submission-in-the-developer-portal).

> [!NOTE]
>
> * If you're still deciding what goes in your plugin, see [Decide what to include in your plugin](/docs/connectors/building/what-to-build)
> * If you want to build a small example plugin and submit it, see [Build your first plugin](/docs/plugins/quickstart)
> * If you want to share a plugin without a public listing, use [your own marketplace](https://code.claude.com/docs/en/plugins/publish) for Claude Code or [roll it out to your whole organization](/docs/plugins/org-rollout)
> * If you came here from [Claude Marketplace](https://claude.com/marketplace), the website where you browse plugins, connectors, partner products, and service partners, you're in the right place: there's no separate Claude Marketplace submission, and you submit to the directory instead

## Before you submit to the directory

A directory listing is either a plugin bundle or an MCP connector.

* If you have a remote MCP server, see [Submit your plugin, and your MCP server as a connector](#submit-your-plugin-and-your-mcp-server-as-a-connector)
* If you submitted through the earlier Claude Console form, see [Move an earlier submission to the developer portal](#move-an-earlier-submission-to-the-developer-portal)

### Confirm you can submit to the directory

You submit from a claude.ai account, and the listing belongs to the organization you submit from. Before you start, confirm each of these:

* **Plan**: Pro, Max, Ultra, Team, or Enterprise. Free accounts can't submit
* **Role**: on Pro, Max, and Ultra, you submit from your own account and there's no role to check. On Team and Enterprise, an Owner can submit. On Enterprise, an Owner can also grant the **Directory** permission to other members through a custom role under [**Organization settings > Roles**](https://claude.ai/admin-settings/roles). If you don't have one of those roles, ask an Owner
* **Which organization**: for a plugin bundle, the first organization to submit a given repository folder holds that listing, and the portal refuses a second organization's submission of the same one. Submit from the organization that should own the listing long term

## Start a submission in the developer portal

You submit and maintain listings in the developer portal at [claude.ai/directory/manage](https://claude.ai/directory/manage).

To start a submission:

**1. Select Submit new**

In the developer portal at [claude.ai/directory/manage](https://claude.ai/directory/manage), select **Submit new**.

**2. Choose the submission type**

Under **What would you like to submit?**, choose **Plugin bundle** or **MCP connector**.

**3. Follow the checklist and submit pages**

Work through the checklist and submit pages for that kind:

* [Plugin pre-submission checklist](/docs/plugins/pre-submission-checklist), then [Submit a plugin](/docs/plugins/submit): for a plugin bundle
* [Connector pre-submission checklist](/docs/connectors/building/review-criteria), then [Submit a connector](/docs/connectors/building/submission): for an MCP connector

## Submit your plugin, and your MCP server as a connector

A plugin bundle is the main thing you submit: one listing that packages whatever the plugin contains, whether that's skills, an MCP connector reference, commands, agents, or any combination. If you also run the remote MCP server that plugin points at, you submit the server as its own MCP connector too. When you start a submission, the developer portal asks which kind you're submitting:

| | Plugin bundle | MCP connector |
| :- | :- | :- |
| What it is | A plugin folder with skills, commands, agents, hooks, and MCP server references | One remote MCP server that people connect to reach your app or data |
| Where it comes from | A GitHub repository, which must be public before the listing goes live | The server's URL, with no repository needed |
| How it's listed | As a plugin with all of its components | As a connector people connect to from the directory |

If you have a remote MCP server, always submit it as an MCP connector, even when a plugin you're submitting already references it. Submitting the server as a connector gives your organization the connector's listing, its dashboard, and the option to pair it with your plugin:

* **The connector's listing**: you edit its details and its authentication configuration
* **The connector's dashboard**: it shows the server's health and usage by tool, which a plugin's **Usage** tab doesn't break out
* **Pairing with your plugin**: when the connector and a plugin bundle that references it are submitted from the same organization, you can pair the two listings

For your own product, make two submissions: the server as an MCP connector, then the plugin bundle whose skills teach Claude how to use it. Point the bundle's MCP server configuration at the same URL, so people who have both see one set of tools rather than two.

Desktop extension listings in the directory are deprecated, and the directory no longer accepts local MCP servers packaged as desktop extensions (MCPB). To distribute a local MCP server through the directory, include it in a plugin bundle. [Compare component support by app](/docs/plugins/platform-support#compare-component-support-by-app) shows where a plugin's local servers run.

Skills aren't a submission type on their own. Put them in a bundle.

## Prepare for review

Anthropic checks every submission before it's listed, and checks a plugin bundle again with each new version.

* **Plugin bundles**: every version gets automated validation and a security scan. The [plugin pre-submission checklist](/docs/plugins/pre-submission-checklist) lists what validation checks
* **MCP connectors**: every submission is scanned automatically for policy compliance and, by default, approved as a Community connector, which you then [publish](/docs/connectors/building/submission#after-you-submit). Anthropic may escalate a listing to Verified review, in which a reviewer tests each tool against the [connector pre-submission checklist](/docs/connectors/building/review-criteria)

Every listing is subject to the [Anthropic Software Directory Terms](https://support.claude.com/en/articles/13145338-anthropic-software-directory-terms) and [Software Directory Policy](https://support.claude.com/en/articles/13145358-anthropic-software-directory-policy).

There's no separate application for the **Verified** label or for where in the directory a listing is placed. Anthropic decides both, and [Connector verification](/docs/connectors/verification#list-your-own-connector) explains how a listing becomes Verified and what each label means to people installing it.

Review time isn't fixed. Your submission's current state shows in the portal, and [Track your directory submission](/docs/directory/submission-status) explains what each status in the portal means and who acts next.

You can ask for Verified status for your organization, which is separate from the label on a connector listing. Select **Help and appeals** on the **Submissions** page of the [developer portal](https://claude.ai/directory/manage), then select **Request verified**. A request needs a paid plan and a proven domain, and a person at Anthropic decides it.

## Move an earlier submission to the developer portal

A listing you submitted before the developer portal existed stays as it is. Move it to the portal to get what the portal adds:

* New versions that the directory scans and, once they're published, serves to the people who have your plugin
* A status for each submission
* Usage figures for a published plugin

The earlier Claude Console form for plugin submissions is no longer supported. To move a submission you made through it, open [**Plugin submissions**](https://platform.claude.com/plugins/submissions) in the Claude Console:

* **A submission with a Withdraw button**: select **Withdraw**. Then submit the plugin again at [claude.ai/directory/manage](https://claude.ai/directory/manage) from a claude.ai account
* **A submission with no Withdraw button**: email `directory@anthropic.com` to have it moved to the developer portal instead of starting a new submission there. If you already saved a draft in the developer portal for the same repository and folder, [delete the draft](/docs/plugins/submit#withdraw-or-delist-a-plugin) first

Until the Console submission is withdrawn or moved, the portal can refuse **Submit for review** for the same repository and folder with **Already submitted by another organization**.

## What a listing gets you

A directory listing gives you:

* **One listing across Claude's apps**: you submit once, and the listing appears in each app that [supports what your plugin contains](/docs/plugins/platform-support)
* **One developer portal for the whole life of a listing**: at [claude.ai/directory/manage](https://claude.ai/directory/manage) you submit, follow each submission's status, publish new versions, see usage, and change or delist the listing. [Track your directory submission](/docs/directory/submission-status) explains each status
* **Updates without resubmitting**: after the first submission, you keep the listing current by merging to the tracked branch as you normally release. The directory picks up each commit, scans it, and once it's published serves it to the people who have your plugin. [Update a published plugin](/docs/plugins/submit#update-a-published-plugin) covers the steps
* **Usage figures**: a published plugin's **Usage** tab shows installs, versions, how often each skill and MCP server runs, and error rates. A listed connector has a dashboard with server health and usage by tool. [Track published plugin usage](/docs/connectors/building/after-publishing#track-published-plugin-usage) and [Manage your directory listing](/docs/connectors/building/managing-your-listing) cover each
* **Sign-up from Claude**: for a Verified MCP connector, you can [add Claude as a sign-in option](/docs/connectors/building/sign-in-with-claude), so that people can sign up for your product while they connect

## Next steps

These pages cover building and submitting a first plugin and, once a listing is published, maintaining it from the same portal:

* [Build your first plugin](/docs/plugins/quickstart): build a small example plugin and submit it to the directory
* [Track your submission](/docs/directory/submission-status): check what your submission's status means and who acts next
* [After publishing](/docs/connectors/building/after-publishing): update your server or plugin, and delist
* [Track published plugin usage](/docs/connectors/building/after-publishing#track-published-plugin-usage): see installs, versions, runs, and error rates on the plugin's **Usage** tab
* [Manage your directory listing](/docs/connectors/building/managing-your-listing): for an MCP connector, check health and usage metrics and edit the listing