# Track your directory submission
Source: https://claude.com/docs/directory/submission-status

Look up the status the developer portal shows for a plugin bundle or MCP connector submission: what it means, who acts next, and who to contact.

After you submit to the directory, the developer portal at [claude.ai/directory/manage](https://claude.ai/directory/manage) shows one status for each submission. The status tells you whether Anthropic is working on the submission, whether it's waiting on you, or whether it's live.

This page is for anyone with a submission in the portal. Review time isn't fixed.

> [!NOTE]
>
> If you haven't submitted yet, see [Publish to the directory](/docs/directory/publish).

Find your status in the table for your submission's kind: [plugin bundle](#plugin-bundle-statuses) or [MCP connector](#mcp-connector-statuses). If nothing is waiting on you and you still need an answer, see [Contact Anthropic about a submission](#contact-anthropic-about-a-submission).

## Plugin bundle statuses

Open the plugin from **Submissions** in the developer portal. The status appears next to the plugin's name, and the card under it says what happens next.

| Status | What it means | Who acts next |
| :- | :- | :- |
| **Draft** | Nothing has been sent to Anthropic yet | You. Select **Continue submission**. |
| **Scanning** | You submitted, and the security scan is waiting to start or running. If a scan attempt fails on Anthropic's side or GitHub's, the directory retries it. | Anthropic. There's nothing to do on your side. |
| **Needs changes** | The newest version didn't pass, or the scanner couldn't fetch or accept the plugin. The plugin's page names what to change. | You. [Fix a failed version](/docs/plugins/submit#fix-a-failed-version) covers pushing a fix and resubmitting. |
| **In review** | An Anthropic reviewer is checking the listing. When the version was held, the card names the category it's held for. The reviewer's decision appears on the plugin's page. | Anthropic |
| **Approved** | The version passed, and it isn't live yet. The card says who publishes it: an Anthropic reviewer, you, or the directory by itself. | Whoever the card names. [Publish a passing version](/docs/plugins/submit#publish-a-passing-version) explains the publish settings. |
| **Published** | A version is live in the directory. The card also says what is happening with any newer version, such as being scanned, waiting with a reviewer, or not passing. A newer version that doesn't pass leaves the published one unaffected. | Nobody, unless the card names a newer version that needs changes |
| **Not live yet** | The submission is marked published, and nothing is listed yet. The directory team has to list it. | Anthropic |
| **Delisted** | The plugin isn't visible in the directory. Select **Relist plugin** to ask for it back. | You, if you want it listed again |
| **Withdrawn** | Nothing is under review or listed | Nobody |

**Approved** doesn't mean people can install the plugin. A plugin is installable only once its status is **Published**.

## MCP connector statuses

Open the connector from the developer portal's list of submissions. A card at the top of the connector's page shows the status, one sentence about it, and the next step when there is one.

A submission doesn't pass through every status in the table. Anthropic scans each connector submission automatically and, by default, approves it as a Community connector, which you then [publish](/docs/connectors/building/submission#after-you-submit).

Some submissions also get a review from a person. Either the scan or a person can ask for changes or decline a listing. [How Anthropic reviews directory submissions](/docs/directory/publish#prepare-for-review) describes the scan and Verified review.

| Status | What it means | Who acts next |
| :- | :- | :- |
| **Draft** | Nothing has been sent to Anthropic yet. A draft can have a note from Anthropic if it was sent back and saved again. | You |
| **In review** | Anthropic is checking the listing. A reviewer who needs anything emails your primary contact. | Anthropic |
| **Changes requested** | Anthropic left a note. Select **View feedback** on the card to read it, then address it and resubmit. | You |
| **Not approved** | Anthropic's notes say why. Select **View feedback** to read them. You can edit the listing and resubmit. | You |
| **Approved** | Anthropic approved the listing, and it isn't in the directory yet. It goes live when someone who can edit the listing publishes it. If you edit the listing before you publish, it returns to draft for another review. | You. Select **Publish**. |
| **Published** | The connector is live in the directory. If you submitted an edit, the card says whether that edit is in review, and the live listing stays until the edit is approved. | Nobody |

[Manage your directory listing](/docs/connectors/building/managing-your-listing) covers reviewer feedback, listing edits, and the health and usage metrics for a published connector.

## Contact Anthropic about a submission

Check the status first. **Scanning** and **In review** mean Anthropic acts next and nothing is waiting on you. When you need to reach Anthropic, use the channel for your submission's kind:

* **Plugin bundle**: open the plugin in the developer portal, open its menu, and select **Get help** or **Contact Anthropic**. To dispute a decision, see [Appeal a refusal or a rejection](/docs/plugins/submit#appeal-a-refusal-or-a-rejection). You can also email `directory@anthropic.com`, where replies can be delayed
* **MCP connector**: email `mcp-review@anthropic.com`

Include the listing's name, the organization you submitted from, and the status the portal shows.

## After your listing is published

A published listing appears in the directory that claude.ai, the Claude desktop and mobile apps, and Cowork share. [Plugin feature support across platforms](/docs/plugins/platform-support) lists which of a plugin's components load on each surface.

A published connector is listed with the **Community** label by default. There's no application for the **Verified** label. [Connector verification](/docs/connectors/verification#list-your-own-connector) explains how a listing becomes Verified and what each label means to people installing it.

## Next steps

* [After publishing](/docs/connectors/building/after-publishing): update your server or plugin, and delist
* [Submit your plugin](/docs/plugins/submit#after-you-submit-a-plugin): follow each new plugin version through the scan, review, and publishing
* [Manage your directory listing](/docs/connectors/building/managing-your-listing): for a connector, read reviewer feedback, edit the listing, and check its metrics